# Agents Charter
Source: https://modelcontextprotocol.io/community/interest-groups/agents

Charter for the MCP Agents Interest Group.

## Group Type

**Interest Group**

## Mission Statement

The Agents Interest Group exists to make interactions with agent-backed systems
interoperable over MCP. Today, these systems are typically exposed as ordinary
tools or through framework-specific integrations, leaving durable execution,
capability discovery, delegation, and multi-turn interaction to ad hoc conventions.
The IG evaluates which remaining gaps require protocol support. Based on production
use cases and prototypes, the group will recommend how to evolve the protocol, create
additional extensions or document how existing MCP primitives should be used consistently.

## Scope

### In Scope

* **Agents Extension Evaluation**: Evaluate agent-backed MCP use cases, including
  agent-as-tool, remote-agent, and supervisor/sub-agent patterns, to determine
  whether an Agents Extension is needed to complement Tasks.
* **Prototypes and Proposals**: Develop narrowly scoped proofs of concept where they
  help determine whether to introduce an Agents Extension, evolve Tasks, or rely on
  existing MCP primitives.
* **Cross-Cutting Concerns**: Coordinate with relevant groups when evaluated agent
  use cases raise tasks, transport, events, skills, authorization, metadata, or
  external-interoperability questions.
* **Documentation**: Document agent-backed MCP use cases, findings, and any
  recommendations produced by the group.

### Out of Scope

* Building or standardizing general-purpose agent frameworks and runtimes, including
  internal choices about planning, memory, model selection, and orchestration. The
  group focuses on behavior at MCP interoperability boundaries rather than host or
  server implementation internals.
* Transport wire formats and session mechanics, which are owned by the Transports WG.
* Tasks, general event delivery, and callback mechanisms, which are owned by the
  Tasks and Events WG.

The charter does not predetermine where inference or agent loops run, or whether a
particular capability belongs in Tasks, an Agents Extension, or existing MCP
primitives. The IG evaluates those questions through its discussions.

### Related Groups

* **[Transports WG](/community/working-groups/transports)** -
  Task polling, multi-round-trip requests, stateless operation, and request
  association depend on transport and message-flow semantics.
* **[Tasks and Events WG](/community/working-groups/tasks-events)** -
  Tasks and proactive task-status and completion notifications are owned by that
  group. The IG provides use cases and requirements as input.

## Leadership

| Role | Name | Organization | GitHub | Term |
| - | - | - | - | - |
| Facilitator | Luca Chang | Amazon Web Services | [@LucaButBoring](https://github.com/LucaButBoring) | Initial |

## Membership

| Name | Organization | GitHub | Discord | Level |
| - | - | - | - | - |
| Luca Chang | Amazon Web Services | [@LucaButBoring](https://github.com/LucaButBoring) | | Facilitator |

## Operations

| Meeting | Frequency | Duration | Purpose |
| - | - | - | - |
| Working Session | Weekly | 30 minutes | Technical discussion, research, and proposal review |

Meetings are published at
[meet.modelcontextprotocol.io](https://meet.modelcontextprotocol.io).

Discord: `#agents-wg`

## Resources

* Group repository:
  [modelcontextprotocol/agents-wg](https://github.com/modelcontextprotocol/agents-wg)

## Discussion Topics

| Item | Status | Target Date | Champion |
| - | - | - | - |
| Agents Extension evaluation and recommendation | In Progress | | TBD |
| Two-level agent definition proof of concept | In Progress | | [@LucaButBoring](https://github.com/LucaButBoring), [@madhaviai](https://github.com/madhaviai) |

### Planned Outputs

* The group publishes an evaluation of whether an Agents Extension is needed to
  complement Tasks, supported by documented use cases and relevant prototype
  evidence.
* Based on that evaluation, the group recommends evolving Tasks, recommends an
  Agents Extension, or documents how existing MCP primitives are sufficient.
* Proposed agent protocol surface is evaluated through prototypes and
  implementation feedback before being advanced.

## Changelog

| Date | Change |
| - | - |
| 2026-08-04 | Initial charter (as the Agents WG) |
| 2026-10-16 | Converted to an Interest Group. Tasks scope moved to the Tasks and Events WG. |