# Authorization Charter
Source: https://modelcontextprotocol.io/community/interest-groups/auth

Charter for the MCP Authorization Interest Group.

## Group Type

**Interest Group**

## Mission Statement

The Authorization Interest Group is the single chartered venue for MCP authorization work. It brings MCP implementers, identity-provider vendors, and security practitioners together to surface real-world authorization problems, decide whether they are worth solving and whether they belong in MCP, and give authors a reliable place to present [SEPs](/community/sep-guidelines), [ext-auth](https://github.com/modelcontextprotocol/ext-auth) drafts, prototypes, and deployment results for cross-topic feedback. The charter defines the scope; discussion and rough consensus happen in one channel and one recurring call, and the work products are drafts and demos rather than new standing groups.

## Scope

### In Scope

* **Deployment experience reports**: how implementers have integrated the current authorization spec (OAuth 2.1, [RFC 9728](https://www.rfc-editor.org/rfc/rfc9728) Protected Resource Metadata, [RFC 7591](https://www.rfc-editor.org/rfc/rfc7591) Dynamic Client Registration, Client ID Metadata Documents) with real authorization servers, and where it falls short
* **Extension interoperability reports**: results of pairing independent implementations of the [ext-auth](https://github.com/modelcontextprotocol/ext-auth) extensions end to end (for example IdP, client, and authorization server through the [Enterprise-Managed Authorization](/extensions/auth/enterprise-managed-authorization) ID-JAG exchange), including IdP capability gaps, workarounds, and conformance scenario input
* **Enterprise identity integration**: requirements and friction points when connecting MCP servers to enterprise IdPs (Okta, Entra ID, Ping, Keycloak, etc.), including SSO, tenant isolation, and admin consent flows
* **Delegated and agentic access**: use cases for on-behalf-of token exchange, downstream resource access, audience restriction, and consent when an MCP client acts through chains of agents or tools
* **Scope and permission granularity**: whether and how MCP servers should advertise fine-grained scopes (per-tool, per-resource) and how clients should request and present them, and authorization granularity beyond scope strings (Rich Authorization Requests, structured denials, remediation hints)
* **Credentials for non-HTTP transports**: patterns for stdio, WebSocket, and future transports where the HTTP authorization spec does not directly apply
* **Client identity and registration**: operator experience with Dynamic Client Registration, Client ID Metadata Documents, software statements, and pre-registered clients
* **Threat modelling input**: cataloguing authorization-related attack surfaces (token confusion, confused-deputy, audience mismatch, redirect handling) to inform Security Best Practices documentation
* **SEP and draft feedback**: authorization-related SEPs, ext-auth drafts, reference implementations, and demos are presented on the call and in `#auth-ig` threads for feedback before and during the [SEP process](/community/sep-guidelines); the IG's rough consensus is recorded in meeting notes for sponsors and Core Maintainers to draw on
* **Problem statements and requirements**: use-case catalogues and recommendations shared in `#auth-ig` threads and on SEP pull requests for consumption by SEP authors

### Out of Scope

* **Accepting SEPs or extensions**: the IG gives feedback and signals support. SEP sponsorship follows the [SEP guidelines](/community/sep-guidelines), and acceptance remains with Maintainers and Core Maintainers
* **Authentication of end users to MCP clients**: how a host application authenticates its own users is a host concern, not a protocol concern
* **Transport security (TLS, mTLS, certificate handling)**: belongs to the Transports WG
* **Server identity, provenance, and trust signalling**: belongs to the Server Card / Registry efforts
* **End-user product configuration walk-throughs**: the IG discusses patterns, not step-by-step setup for individual IdP products. Vendor-reported constraints on what an authorization server or IdP can or cannot implement *are* in scope as deployment experience
* **Competitively sensitive or non-public business information**, per the [MCP Antitrust Policy](/community/antitrust)

### Related Groups

* **[Security IG](/community/interest-groups/security)**: token-audience confusion, issuer validation, and account-linking risks sit at the boundary between the two groups
* **[Transports WG](/community/working-groups/transports)**: authorization is currently specified at the HTTP transport level; changes to transports affect where credentials are carried
* **Agents IG**: delegated/on-behalf-of access and consent for multi-agent chains overlap heavily with agentic use cases
* **[Server Card WG](/community/working-groups/server-card) / [Registry](/community/working-groups/registry)**: client and server identity, discovery metadata, and trust establishment intersect with how authorization servers and resource servers are located and verified
* **SDK Maintainers**: SDKs ship the auth client implementations; IG findings should inform cross-SDK auth ergonomics and defaults

## Leadership

| Role | Name | Organization | GitHub | Term |
| - | - | - | - | - |
| Facilitator | Aaron Parecki | Okta | [@aaronpk](https://github.com/aaronpk) | Initial |
| Facilitator | Darin McAdams | Amazon | [@D-McAdams](https://github.com/D-McAdams) | Initial |
| Facilitator | Paul Carleton | Anthropic | [@pcarleton](https://github.com/pcarleton) | Initial |

## Membership

Open to anyone; no formal membership or approval step is required to join the channel, attend calls, or contribute. The group particularly seeks identity-provider vendors, MCP client and server implementers shipping authorization support, and operators integrating MCP with enterprise IdPs.

Join the `#auth-ig` channel on the [MCP Contributors Discord](/community/communication#discord) and start or join a thread for your topic. Calls are open and attendance is optional — async participation in Discord threads is equally valued.

## Operations

| Meeting | Frequency | Duration | Purpose |
| - | - | - | - |
| Auth IG Call | Every 2 weeks | 45 min | Agenda-driven: problem pitches, SEP and draft progress, demos, deployment reports |

Discord: [#auth-ig](https://discord.com/channels/1358869848138059966/1360835991749001368)

### One channel, threads per topic

All authorization discussion happens in `#auth-ig`, with one Discord thread per topic (for example a SEP number, a draft name, or a deployment pairing). There are no per-topic channels. Meeting agendas and notes live in the channel's per-call agenda thread, with a link cross-posted to [GitHub Discussions](https://github.com/modelcontextprotocol/modelcontextprotocol/discussions) as the [group governance rules](/community/working-interest-groups) require.

### Agenda-driven calls

The call keeps a fixed biweekly slot, but each meeting is built from its agenda:

1. A facilitator opens an agenda thread in `#auth-ig` ahead of each call. Anyone may request a slot by replying with the topic, the ask (feedback, decision, awareness), and the time needed.
2. Facilitators agree the agenda and hand out time slots before the call.
3. If the agenda is thin, the call is cancelled in the thread and the slot is kept for next time.

Typical slots are a problem pitch, a progress update on a SEP or ext-auth draft, a demo of a prototype or reference implementation, or a deployment or interoperability report from implementers of a shipped extension.

### From problem to SEP

Two standing questions are asked of every problem pitch before anyone invests in a SEP:

* **Is this a problem worth solving?** Is there real deployment demand, and is the gap in the protocol rather than in one product?
* **Does it belong here?** Is the right home the core specification, an official extension in ext-auth, an unofficial extension, or an upstream standards body?

When the answer to both is yes, the proposer drafts a SEP or ext-auth pull request through the normal [SEP process](/community/sep-guidelines), gets sponsorship as the [SEP guidelines](/community/sep-guidelines#sponsors) describe, and returns to the call to present progress and demos as the draft matures. The IG does not charter a sub-group, channel, or meeting series per topic. Contributors who already meet separately on a topic are welcome to keep doing so, and bring outcomes back to the call as agenda slots. A separate [Working Group](/community/working-interest-groups) can still be proposed through the standard process when a deliverable genuinely needs its own decision rights, but that is the exception rather than the default path.

## Deliverables & Success Metrics

The IG's outputs are the drafts and demos that pass through it: authorization SEPs and ext-auth specifications with recorded IG feedback, reference implementations and conformance scenarios, interoperability and deployment reports, and published meeting notes. The IG stewards [modelcontextprotocol/ext-auth](https://github.com/modelcontextprotocol/ext-auth), where authorization extension specifications land via PR. Success looks like authorization proposals reaching Core Maintainer review with cross-topic feedback already incorporated, and shipped extensions accumulating independent interoperable implementations.

### Consolidated channels

The following Discord channels previously hosted authorization sub-groups. They are archived (read-only) as of this re-charter and their topics continue as `#auth-ig` threads and agenda slots. The [Enterprise-Managed Authorization IG](/community/interest-groups/enterprise-managed-authorization) is folded into this group on the same basis: EMA implementers bring interoperability and deployment progress to the call as presentation slots rather than to a standing separate group.

| Former channel | Topic | State at consolidation | Continues as |
| - | - | - | - |
| `#auth-wg-client-registration` | Dynamic Client Registration, Client ID Metadata Documents, software statements, pre-registration | Completed | `#auth-ig` threads as needed |
| `#auth-wg-mixup-protection` | Authorization-server mix-up and token-audience confusion mitigations | Completed | `#auth-ig` threads as needed |
| `#auth-wg-profiles` | Client Credentials, Enterprise-Managed Authorization, DPoP, Workload Identity Federation extensions | Completed | `#auth-ig` DPoP and Workload Identity Federation threads |
| `#auth-wg-tool-scopes` | Per-tool scope advertisement, step-up authorization, client-side scope accumulation | Active | `#auth-ig` thread |
| `#auth-wg-fine-grained-authz` | Rich Authorization Requests ([RFC 9396](https://www.rfc-editor.org/rfc/rfc9396)), structured denials, remediation hints | Active | `#auth-ig` SEP-2643 / fine-grained authorization thread |
| `#auth-wg-improve-devx` | Best-practices guidance and tutorials beyond the normative spec | Dormant | `#auth-ig` threads as needed |
| `#enterprise-managed-auth-ig` | EMA extension interoperability (IdP, client, authorization server) | Active | `#auth-ig` EMA interop thread and deployment-report slots |

## Changelog

| Date | Change |
| - | - |
| 2026-11-10 | SEP sponsorship statements defer to the [SEP guidelines](/community/sep-guidelines) |
| 2026-08-17 | Re-charter: single venue and channel for authorization work; agenda-driven calls; SEP feedback in scope; `#auth-wg-*` channels and the Enterprise-Managed Authorization IG folded in |
| 2026-06-02 | Initial charter |