# Enterprise Interest Group Charter
Source: https://modelcontextprotocol.io/community/interest-groups/enterprise

Charter for the MCP Enterprise Interest Group.

## Group Type

**Interest Group**

## Mission Statement

The Enterprise IG identifies and documents the requirements gaps that enterprises encounter when deploying MCP in production. As MCP adoption scales across regulated industries and large organizations, enterprise teams face recurring gaps in areas such as authentication integration, identity propagation, audit and compliance, gateway behavior, scalability and resilience, and configuration management that are not yet addressed at the protocol level. The group brings together enterprise practitioners to capture these gaps as problem statements and structured recommendations, and to channel them to the relevant Working Groups for specification work. Governance and best-practice patterns may emerge from these discussions, but the group’s core mandate is surfacing protocol-level requirements, not maintaining a general best-practices catalog.

All discussions and sessions are protocol-focused and vendor-neutral. The Enterprise IG is not a venue for product pitches or vendor-specific marketing. Participants contribute as practitioners sharing deployment experience and requirements, not as representatives promoting commercial solutions.

## Scope

### In Scope

* **Enterprise Requirements Gaps (overarching focus)**: The group’s primary mandate is identifying enterprise deployment requirements that are not addressed at the MCP protocol level today and turning them into problem statements and recommendations for the relevant Working Groups. Each requirement is captured with the enterprise opportunity it represents, not only the pain point, since closing these gaps is what unlocks broader enterprise adoption and value. The specific domains below are explored through that lens; governance and best-practice patterns are documented only where they surface a protocol-level gap:
* **Enterprise Authentication and Identity**: Discussion of enterprise-managed auth patterns including IdP integration (SSO, SAML, OIDC), token lifecycle management, On-Behalf-Of (OBO) token exchange flows, and fine-grained authorization (Rich Authorization Requests). Gathering requirements to inform the Authorization IG and related SEPs.
* **Identity Propagation and Session Context**: Defines how verified identity is surfaced and conveyed across MCP clients, servers, and downstream services for policy enforcement and audit. This includes spawned-agent and delegated-agent use cases: identity lineage, least-privilege for child agents, descendant revocation, and auditability across multi-agent chains, which is adjacent to authentication but distinct in focus.
* **Audit, Observability, and Compliance**: Exploration of standardized audit trail formats for MCP tool invocations, integration with enterprise SIEM and observability platforms, and evidence generation for compliance frameworks (SOC 2, HIPAA, GDPR, EU AI Act). Includes sector-specific compliance patterns such as PHI handling and BAA-scoped data flows in healthcare environments.
* **Gateway and Proxy Behavior**: Documentation of enterprise deployment patterns where MCP traffic routes through API gateways, load balancers, reverse proxies, and security proxies. With the move to a stateless protocol core in the 2026-07-28 release, the focus shifts from session affinity to gaps that persist in a stateless model: header and context propagation, authorization handoff across proxies, and policy enforcement at the gateway.
* **Scalability and Resilience**: Running MCP at enterprise scale across regions and availability zones. With the stateless core enabling horizontal scaling without sticky sessions, the focus is on failover, load distribution, and reliability for mission-critical deployments.
* **MCP in Enterprise Architecture**: Definition of how MCP fits into broader enterprise architecture, including integration with existing middleware, data platforms, and agent orchestration layers.
* **Configuration Portability and Deployment**: Discussion of challenges in deploying MCP servers across heterogeneous client environments, multi-tenant configuration patterns, and enterprise-scale rollout practices.
* **Interceptors and Middleware**: Exploration of use cases for request/response interception in MCP pipelines, including PII redaction, compliance validation, content filtering, and hallucination detection. Gathering requirements that may inform future specification work on middleware patterns.
* **Problem Statements and Use Cases**: Documentation of enterprise pain points and production failure scenarios (anonymized) to build an evidence base for prioritizing specification work.
* **Recommendations to Working Groups**: Providing structured input from enterprise practitioners to the Authorization IG, Security IG, Gateways IG, and other groups on enterprise-specific requirements.

### Out of Scope

* Writing or owning SEPs. The Enterprise IG produces problem statements, use cases, and recommendations. Concrete specification changes are driven through the appropriate Working Groups.
* Discussion of product-specific or vendor-specific solutions. Discussions must remain vendor-neutral and focused on protocol-level patterns.
* General MCP support or onboarding. The group focuses on enterprise deployment challenges, not introductory MCP topics.
* Overlapping directly with the Authorization IG's specification work. The Enterprise IG gathers enterprise auth requirements and feeds them to the Authorization IG rather than proposing auth protocol changes.

### Related Groups

#### Working Groups

* **[Transports WG](/community/working-groups/transports)** — Transport-level needs for enterprise support (non-functional requirements such as latency and horizontal scaling) are bundled and provided as input to the Transports WG.
* **Extensions WG** — Requirements for extensions other than authorization are bundled and provided as input to the Extensions WG.

#### Interest Groups

* **[Authorization IG](/community/interest-groups/auth)** — Enterprise auth requirements (IdP integration, OBO flows, RAR) are gathered and provided as input to the Authorization IG's specification work.
* **Security IG** — Overlapping interest in runtime security, tool poisoning, and credential management. The Enterprise IG focuses on the organizational and governance dimensions; the Security IG focuses on threat models and protocol-level mitigations.
* **Gateways IG** — Direct overlap on gateway/proxy behavior patterns. The Enterprise IG provides enterprise deployment context; the Gateways IG focuses on technical gateway specifications.
* **Financial Services IG** — Several enterprise concerns (compliance, audit, regulated environments) overlap with the FS-IG. Cross-posting and joint sessions will be coordinated where appropriate.

## Leadership

| Role | Name | Organization | GitHub | Term |
| - | - | - | - | - |
| Facilitator | Raghu Chandra | Independent | [@raghu-chandra-mcp](https://github.com/raghu-chandra-mcp) | 6 months |
| Facilitator | Yannj_Fr | MCPApps Builders | [@yannj-fr](https://github.com/yannj-fr) | 6 months |

## Membership

| Name | Organization | GitHub | Discord | Level |
| - | - | - | - | - |
| Raghu Chandra | Independent | [@raghu-chandra-mcp](https://github.com/raghu-chandra-mcp) | raghu.chandra | Facilitator |
| Yannj_Fr | MCPApps Builders | [@yannj-fr](https://github.com/yannj-fr) | yannj_fr | Facilitator |
| Peder H P | Saxo Bank | [@pederhp](https://github.com/pederhp) | | Participant |
| Derek Lewis | Silex Data Solutions | [@derekelewis](https://github.com/derekelewis) | dlewis.io | Participant |
| Aman s | Independent Researcher; Blue Shield of California | [@aman210122](https://github.com/aman210122) | | Participant |
| Ola | Nordstrom / MCP Maintainer | [@olaservo](https://github.com/olaservo) | | Participant |
| Varun | TraceForce | [@vawadhwa88](https://github.com/vawadhwa88) | | Participant |
| Markus Mueller | Boomi | [@mquadrat](https://github.com/mquadrat) | | Participant |
| Aaron Parecki | Okta | [@aaronpk](https://github.com/aaronpk) | | Participant |
| cayerbe | GNS-Foundation | [@GNS-Foundation](https://github.com/GNS-Foundation) | cayerbe | Participant |
| Anishma | EmpowerID | [@anishma](https://github.com/anishma) | | Participant |
| Lin Sun | Solo.io | [@linsun](https://github.com/linsun) | | Participant |
| Joey Orlando | Archestra | [@joeyorlando](https://github.com/joeyorlando) | | Participant |

## Operations

| Meeting | Frequency | Duration | Purpose |
| - | - | - | - |
| Working Session | Monthly | 60 min | Use case discussion, pain point cataloging, cross-group coordination |

Discord: #enterprise-ig

### Decision Process for Recommendations

The Enterprise IG produces non-binding use cases, problem statements, and functional and non-functional requirements. To ensure clarity and avoid downstream process debates, the following applies:

* **Problem statements and use cases** are contributed asynchronously via GitHub Discussions or Discord threads and reviewed during monthly meetings.
* **Recommendations to Working Groups** are finalized through lazy consensus among participants, with a 7-day review period posted on GitHub. If no objections are raised, the recommendation is considered approved.
* **Facilitators** are responsible for packaging approved recommendations and delivering them to the relevant Working Group or Interest Group.

## Deliverables (Optional)

As an Interest Group, the Enterprise IG does not produce binding deliverables. The following are planned discussion outputs:

| Item | Status | Target Date | Champion |
| - | - | - | - |
| Enterprise Pain Points Catalog | Planned | Q2 2026 | Raghu Chandra |
| Healthcare & Compliance Use Cases (PHI, BAA) | Planned | Q3 2026 | Aman s |
| Enterprise Auth Requirements (input to Authorization IG) | Planned | Q3 2026 | TBD |
| Gateway Deployment Patterns Document | Planned | Q3 2026 | TBD |

## Changelog

| Date | Change |
| - | - |
| 2026-04-13 | Initial charter filed |