# Financial Services Charter
Source: https://modelcontextprotocol.io/community/interest-groups/financial-services

Charter for the MCP Financial Services Interest Group.

## Group Type

**Interest Group**

## Mission Statement

The Financial Services Interest Group (FSIG) brings together participants from regulated financial institutions to identify shared MCP
adoption and interoperability problems, exchange implementation experience, and connect those needs to existing protocol capabilities and
community work. Its default approach is to first identify how existing MCP primitives and publicly shareable industry patterns address a
problem, then bring any unresolved protocol gap to the appropriate Working Group (WG). Where no WG covers a widely acknowledged problem with
a clear potential deliverable, FSIG helps gather cross-community interest and contributors to propose a WG through [MCP group governance](/community/working-interest-groups#forming-a-group).

FSIG may discuss and recommend potential solutions, and collaborate with relevant Working Groups to prototype approaches, including
exploratory finance-specific extensions.

## Scope

### In Scope

* **Auditability and operational control**. Identify what a financial institution needs to know about an MCP tool call to review an action or investigate an incident.
* **Data lineage and citation**. Identify how clients can trace financial data returned through MCP to its source and preserve citations when presenting it.
* **Data handling**. Examine what information a client needs when a tool result contains data subject to usage or redistribution restrictions.
* **Problem discovery and shared implementation experience**: collecting cross-institution use cases, documenting common constraints, and
  sharing public examples of how existing MCP primitives and complementary implementation patterns can be combined within the current spec
* **Solution exploration**: discussing and, where useful, prototyping possible approaches or experimental extensions to test feasibility
  and clarify requirements, without treating FSIG as the default owner of standards-track deliverables
* **Interoperability across institutions**: identifying reusable patterns and gaps while avoiding institution-specific prescriptions or
  duplicative protocol development
* **WG collaboration and referrals**: connecting unresolved problems, evidence and interested participants to existing WGs responsible for
  the relevant technical scope
* **New WG incubation**: when a broadly relevant gap has no existing WG, gathering cross-IG and wider community interest, potential
  contributors and a clear problem statement to support a proposed WG under the [group formation
  rules](/community/working-interest-groups#forming-a-group)
* **SEP input**: contributing problem statements, use cases, implementation experience and draft proposals in collaboration with relevant
  WGs

### Out of Scope

* **Independent ownership of standards-track protocol changes**: FSIG does not independently sponsor SEPs or substitute for a WG's
  delegated technical decision-making and delivery role; exploratory solutions and extensions may inform WG work
* **Competitively sensitive or non-public business information**: pricing, costs, margins, customer lists, market segmentation, and
  competitive strategy, per the [MCP Antitrust Policy](/community/antitrust)
* **General security threat modeling**: MCP-wide attack-surface analysis belongs to the [Security IG](/community/interest-groups/security).
  This group provides financial-sector requirements as input and consumes its threat models
* **Authorization protocol mechanics**: OAuth flows, scopes, client registration, and token handling belong to the [Authorization
  IG](/community/interest-groups/auth)
* **Product-specific compliance guides**: step-by-step configuration for an individual host application, cloud platform, or institution is
  documentation for that product rather than protocol work
* **Legal, regulatory, and commercial advice or coordination**: legal interpretation, regulatory policy positions, procurement, commercial
  terms, and engagement with regulators or industry bodies on their behalf

### Related Groups

* FSIG shares financial-sector incident review use cases with the [Security IG](/community/interest-groups/security) and draws on its threat models.
* **[Authorization IG](/community/interest-groups/auth)**: identity and access control for sensitive financial data sit at the boundary
  between the two groups
* **[Tool Annotations IG](/community/interest-groups/tool-annotations)**: trust and sensitivity annotations are directly relevant to
  financial tool exposure; the FSIG provides requirements as input
* FSIG brings use cases involving the observation of tool calls to the [Interceptors WG](/community/working-groups/interceptors).
* **[Registry WG](/community/working-groups/registry)**: server provenance and publishing metadata intersect with financial supply-chain
  and admission concerns

## Leadership

| Role | Name | Organization | GitHub | Term |
| - | - | - | - | - |
| Facilitator | Sambhav Kothari | Bloomberg | [@sambhav](https://github.com/sambhav) | Initial |
| Facilitator | Peder Holdgaard Pedersen | Saxo Bank | [@PederHP](https://github.com/PederHP) | Initial |

## Membership

| Name | Organization | GitHub | Discord | Level |
| - | - | - | - | - |
| Xin Fu | Bloomberg | [@imfing](https://github.com/imfing) | *TBD* | Participant |
| Kengo Arao | Bloomberg | [@KengoA](https://github.com/KengoA) | *TBD* | Participant |
| King Yew Choo | True Primary | [@kingyewchoo](https://github.com/kingyewchoo) | kingyewchoo | Participant |

Open to anyone. Join the `#financial-services-ig` channel on the [MCP Contributors Discord](/community/communication#discord). Calls are
open and no approval is required to attend or contribute. The group especially welcomes contributors from regulated institutions who can
bring real-world deployment constraints and help drive proposals forward.

## Operations

FSIG meets **monthly, for up to 60 minutes** initially, as an open industry forum for sharing common problems, exchanging experience with
existing MCP capabilities, and helping participants find relevant Working Groups and opportunities to contribute. Facilitators may revisit
the cadence if recurring topics, sustained interest, or the volume of proposed agenda items warrants more frequent meetings.

Meetings use a lightweight, community-driven agenda, not fixed time allocations. Recurring prompts may include introductions and ways to get
involved, shared problems, existing approaches using MCP primitives, relevant WG/IG work, and follow-ups. Facilitators invite agenda
suggestions in a thread in `#financial-services-ig` ahead of each meeting; anyone can reply with topics or questions. The discussion remains
free-flowing, with Facilitators helping route detailed technical work to WGs.

The agenda or a link to it is posted in the GitHub Discussions Meeting Notes category before the meeting, and notes are published to that
discussion within 48 hours, as required by [MCP meeting governance](/community/working-interest-groups#meetings-and-channels). Calendar
entries are published at least seven days ahead, meetings are open to all, and the Code of Conduct and Antitrust Policy apply. This
Discord-first agenda workflow follows the approaches used by the [Security IG](/community/interest-groups/security) and [Authorization IG](/community/interest-groups/auth).

Discord: [#financial-services-ig](https://discord.gg/modelcontextprotocol)

## Discussion Topics

The following are illustrative examples of topics relevant to MCP adoption in financial services, not predefined deliverables. This list is
not exhaustive and will evolve based on community interest.

| Topic | Illustrative discussion question |
| - | - |
| **Auditability and operational control** | If a connection drops after an order is submitted, what can the client establish about the outcome? |
| **Data lineage and citation** | Can a reader trace a reported figure to the filing and reporting period it came from? |
| **Data handling** | When a result combines licensed market data with a public filing, can the client tell which data the restriction applies to? |

## Changelog

| Date | Change |
| - | - |
| 2026-11-20 | Proposed clarification of problem-first scope, existing-solution discovery and WG-led escalation; subject to Core Maintainer approval |
| 2026-06-25 | Initial charter |