# Scientific Computing Charter
Source: https://modelcontextprotocol.io/community/interest-groups/scientific-computing

Charter for the MCP Scientific Computing Interest Group.

## Group Type

**Interest Group**

## Mission Statement

The Scientific Computing Interest Group explores use cases for MCP in scientific and engineering
workflows. The interest group gathers use cases from research and industry practitioners to understand
any gaps that would warrant extension development or protocol improvements, which may lead to the
formation of working groups.

## Scope

### In Scope

* **Quantities, units, uncertainty**: representing physical quantities with units of measure,
  dimensional information, uncertainty in tool inputs and outputs, and quantity kinds, so that agents and
  clients can establish guardrails to enforce physical constraints
* **Reproducibility and provenance**: capturing the parameters, software and solver versions, and other
  inputs needed to reproduce computational results obtained through MCP
* **Arrays and numerical datasets**: conveying arrays, tensors, tabular data, and datasets that are too
  large for a model's context, including how such payloads are referenced and passed to tools
* **Long-running computation**: simulations, solver runs, and batch or HPC job submission, and how
  they map onto MCP's tasks architecture for asynchronous execution, progress, and cancellation mechanisms
* **Interoperability with existing scientific standards**: how MCP should relate to established
  domain formats, vocabularies, and ontologies rather than re-inventing them
* **Cross-domain use-case determination**: collecting requirements from physics, chemistry, biology,
  earth and climate science, astronomy, and engineering, and identifying recurring requirements

### Out of Scope

* **Defining scientific data formats or vocabularies**: unit systems, file formats, and domain
  ontologies are maintained by existing standards bodies and communities; this group discusses how
  MCP interoperates with them, not how they should be designed
* **Building or maintaining domain MCP servers**: individual servers for a particular software package,
  code, or dataset are valuable inputs to the group's use-case gathering, but building them is not
  protocol work
* **Authorization and identity mechanics**: OAuth flows, scopes, and token handling belong to the
  [Authorization IG](/community/interest-groups/auth)

### Related Groups

* **[Tasks and Events WG](/community/working-groups/tasks-events)**: Tasks are the foundation for the long-running
  simulation and job-submission workflows for high-performance computing
* **[Interceptors WG](/community/working-groups/interceptors)**: interceptors are a potential
  implementation path for validating correctness and normalizing units between clients and servers
* **[File Uploads WG](/community/working-groups/file-uploads)**: input datasets, mesh and geometry
  files, and other large files must be considered
* **[Progressive Disclosure WG](/community/working-groups/progressive-disclosure)**: scientific servers often
  expose large, hierarchical tool surfaces that motivate organization beyond flat lists
* **[Registry WG](/community/working-groups/registry)**: publishing and discovering servers for shared
  scientific software and datasets intersects with registry metadata

## Leadership

| Role | Name | Organization | GitHub | Term |
| - | - | - | - | - |
| Facilitator | Cory Kinney | — | [@corykinney](https://github.com/corykinney) | Initial |

## Operations

| Meeting | Frequency | Duration | Purpose |
| - | - | - | - |
| Working Session | TBD | TBD | Use-case sharing, technical discussion |

Open to anyone. Join the [#scientific-computing-ig](https://discord.com/channels/1358869848138059966/1540132675174535228) channel on the
[MCP Contributors Discord](/community/communication#discord).

## Discussion Topics

The following themes form the IG's initial agenda. This list is not exhaustive and will evolve as the
group identifies new areas of interest.

| Item | Name | Status | Champion |
| - | - | - | - |
| — | Quantities extension: units, dimensions, and semantics in tool schemas | Open | — |
| — | Reproducibility: provenance and versioning metadata for computed results | Open | — |
| — | Standards interoperability: relating MCP to existing scientific formats and vocabularies | Open | — |

## Changelog

| Date | Change |
| - | - |
| 2026-08-24 | Initial charter |