# Security Charter
Source: https://modelcontextprotocol.io/community/interest-groups/security

Charter for the MCP Security Interest Group.

## Group Type

**Interest Group**

## Mission Statement

The Security Interest Group is the first stop for MCP-specific security topics. It vets incoming
threats, security-relevant proposals, and disclosure questions, then routes validated work to the
Working Group or [SEP](/community/sep-guidelines) that owns it.

## Scope

### In Scope

* **Triage and routing**: receiving security topics raised on Discord or GitHub and handing them
  to the owning group (Auth IG, Transports WG, Registry WG, Tool Annotations IG, SDK maintainers)
* **Threat modeling**: developing and maintaining a shared, layered view of MCP attack surfaces
  spanning admission and identity, caller governance, runtime behavior, interception and enforcement,
  and auditability, to give individual proposals a common frame of reference
* **Server identity, attestation, and admission**: requirements for establishing that a server is
  what it claims to be before a client dispatches to it, including signed assertions, trust roots,
  and the boundary between protocol-level and registry-level verification
* **Supply chain and provenance**: integrity of locally executed server binaries and packages
  (typosquatting, unpinned dependencies, unsigned artifacts) and how clients can verify what they
  spawn
* **Runtime drift and post-admission change**: treatment of tool, schema, or behavior changes after
  a server has been approved, and whether such changes are versioning, re-approval, or security
  events
* **Auditability and observability**: requirements for tamper-evident records of what a tool call
  did and under what authority, for compliance and incident review
* **Transport-adjacent security**: secrets handling, process isolation, and unauthenticated surface
  area for stdio and other non-HTTP transports where the HTTP authorization specification does not
  apply
* **Security Best Practices documentation**: authoring and reviewing entries in the
  [Security Best Practices](/docs/tutorials/security/security_best_practices) guidance, including
  liaising with external bodies such as OWASP GenAI and CoSAI on MCP-specific content
* **Vulnerability disclosure routing**: providing a known point of contact for reporters who have
  filed a private security advisory against an MCP repository and need help reaching the right
  maintainer

### Out of Scope

* **Authorization protocol mechanics**: OAuth flows, scopes, client registration, and token handling
  belong to the [Authorization IG](/community/interest-groups/auth) and its spawned Working Groups
* **Transport wire security**: TLS, mTLS, and certificate handling belong to the Transports WG
* **Tool annotation design**: the annotation model itself belongs to the
  [Tool Annotations IG](/community/interest-groups/tool-annotations). This group provides security
  requirements as input
* **Registry service operation**: running and securing the hosted Registry service belongs to the
  [Registry WG](/community/working-groups/registry). This group provides threat input on provenance and
  publishing
* **Product-specific hardening guides**: step-by-step configuration for individual host applications
  or cloud platforms is documentation for those products rather than protocol work
* **Competitively sensitive or non-public business information**, per the
  [MCP Antitrust Policy](/community/antitrust)

### Related Groups

* **[Authorization IG](/community/interest-groups/auth)**: token confusion, audience mismatch, and SSRF in
  metadata discovery sit at the boundary between the two groups
* **[Tool Annotations IG](/community/interest-groups/tool-annotations)**: trust and sensitivity annotations
  ([SEP-1913](https://github.com/modelcontextprotocol/modelcontextprotocol/pull/1913)) span both
  groups
* **[Interceptors WG](/community/working-groups/interceptors)**: interceptors are the primary enforcement
  point for runtime security decisions surfaced here
* **[Server Card WG](/community/working-groups/server-card) / [Registry WG](/community/working-groups/registry)**:
  server identity, provenance, and discovery metadata intersect with admission and supply-chain
  concerns
* **[Transports WG](/community/working-groups/transports)**: stdio process isolation and unauthenticated method surface
* **SDK Maintainers**: coordinated handling of SDK security advisories and cross-SDK security
  defaults

## Leadership

| Role | Name | Organization | GitHub | Term |
| - | - | - | - | - |
| Facilitator | Den Delimarsky | Anthropic | [@localden](https://github.com/localden) | Initial |
| Facilitator | Paul Carleton | Anthropic | [@pcarleton](https://github.com/pcarleton) | Initial |

## Membership

| Name | Organization | GitHub | Discord | Level |
| - | - | - | - | - |
| Sam Morrow | GitHub | [@SamMorrowDrums](https://github.com/SamMorrowDrums) | `sammorrowdrums` | Participant |
| Ola Hungerford | Nordstrom | [@olaservo](https://github.com/olaservo) | `olaservo` | Participant |
| Peder Holdgaard Pedersen | Saxo Bank | [@PederHP](https://github.com/PederHP) | `pederhp` | Participant |
| Stefano Ortolani | Broadcom | [@ostefano](https://github.com/ostefano) | `ostefano.` | Participant |

Open to anyone. Join the `#security-ig` channel on the
[MCP Contributors Discord](/community/communication#discord). Discussion runs asynchronously in
the channel between calls, and the agenda for each monthly call is assembled there. The group is
looking for contributors who will engage with proposals and help drive work forward rather than
observe.

## Operations

| Meeting | Frequency | Duration | Purpose |
| - | - | - | - |
| Forum call | Monthly | 45 min | Triage and routing of topics on the published agenda, WG proposal scoping |
| Digest | Monthly | n/a | Summary of routed items, open topics, and advisories |

The facilitators post a call for agenda in `#security-ig` ahead of each monthly call, and anyone
can add topics to it.

Discord: [#security-ig](https://discord.com/channels/1358869848138059966/1379811011669921883)

Meeting notes are posted to the
[Meeting Notes - Security IG](https://github.com/modelcontextprotocol/modelcontextprotocol/discussions/categories/meeting-notes-security-ig)
category in GitHub Discussions.

## Discussion Topics

The following items form the IG's current discussion agenda. This list is not exhaustive and will
evolve as the group identifies new areas of interest.

| Item | Name | Status | Champion |
| - | - | - | - |
| — | SDK vulnerability disclosure | In progress | Facilitators |
| — | Runtime drift: `list_changed` semantics after approval | Open | — |
| — | Supply-chain integrity: protocol, registry, or companion standard | Open | — |
| — | Tool identity across servers | Open | — |
| — | Capability declarations: hints or contracts (joint with [Tool Annotations IG](/community/interest-groups/tool-annotations)) | Open | — |

## Changelog

| Date | Change |
| - | - |
| 2026-08-26 | Restructured as a routing group, replaced biweekly office hours with a monthly agenda-driven call and digest (core maintainer meeting, [discussion #3316](https://github.com/modelcontextprotocol/modelcontextprotocol/discussions/3316)) |
| 2026-06-13 | Initial charter |