# Tool Annotations Charter
Source: https://modelcontextprotocol.io/community/interest-groups/tool-annotations

Charter for the MCP Tool Annotations Interest Group.

## Group Type

**Interest Group**

## Mission Statement

The Tool Annotations Interest Group explores the role of tool annotations in enabling safe, usable agentic systems across the MCP ecosystem. Today, six independent SEPs propose annotation changes, each solving real problems but lacking the coherent, cross-cutting perspective that a dedicated group can bring. The IG gathers use cases from server and client authors, evaluates existing and proposed annotations, and considers the long-term future of the annotation model, including whether runtime annotations, tool response annotations, and other extensions belong in the protocol.

## Scope

### In Scope

* **Evaluation of existing annotations**: Assess whether the current set of tool annotations (`readOnlyHint`, `destructiveHint`, `idempotentHint`, `openWorldHint`) adequately serves server and client authors
* **Discussion of proposed annotations**: Review and provide feedback on SEPs proposing new or modified tool annotations (trust/sensitivity, agency, model preferences, and others)
* **Future of the annotation model**: Explore whether runtime annotations, tool response annotations, or structural changes to the annotation system are worth adding to the protocol
* **Use-case gathering**: Collect real-world use cases from server authors, client authors, and host applications to ground annotation decisions in practical needs
* **Problem statements and recommendations**: Produce recommendations for Working Groups or SEP authors on annotation design, coherence, and prioritization

### Out of Scope

* **Binding specification changes**: The IG produces recommendations, not binding decisions; specification changes are made through the SEP process
* **Implementation work**: Building SDK features or reference implementations (may be explored in the [experimental repo](https://github.com/modelcontextprotocol/experimental-ext-tool-annotations) but is not the IG's primary purpose)
* **Non-annotation tool changes**: Changes to tool discovery, invocation, or lifecycle that do not relate to annotations
* **Resource annotations**: While related, resource-level annotation work is tracked separately unless it directly intersects with tool annotation design

### Related Groups

* **Security IG** - Trust and sensitivity annotations ([SEP-1913](https://github.com/modelcontextprotocol/modelcontextprotocol/pull/1913)) span both groups' interests
* **[Skills Over MCP WG](/community/working-groups/skills-over-mcp)** - Skill-level metadata may interact with tool annotations for discovery and filtering

## Leadership

| Role | Name | Organization | GitHub | Term |
| - | - | - | - | - |
| Facilitator | Sam Morrow | GitHub | [@SamMorrowDrums](https://github.com/SamMorrowDrums) | Initial |
| Facilitator | Robert Reichel | OpenAI | [@rreichel3](https://github.com/rreichel3) | Initial |

## Membership

| Name | Organization | GitHub | Discord | Level |
| - | - | - | - | - |
| Sam Morrow | GitHub | [@SamMorrowDrums](https://github.com/SamMorrowDrums) | | Facilitator |
| Robert Reichel | OpenAI | [@rreichel3](https://github.com/rreichel3) | | Facilitator |
| Matt Carey | Anthropic | [@mattzcarey](https://github.com/mattzcarey) | | Participant |
| Kapil Sharma | Microsoft | [@kapil8811](https://github.com/kapil8811) | | Participant |
| Connor Peet | Microsoft | [@connor4312](https://github.com/connor4312) | | Participant |
| Ola Hungerford | Nordstrom | [@olaservo](https://github.com/olaservo) | | Participant |
| Gökhan Arkan | GitHub | [@gokhanarkan](https://github.com/gokhanarkan) | | Participant |
| Joanna Krzek-Lubowiecka | GitHub | [@joannakl](https://github.com/joannakl) | | Participant |
| Maxi Boch | Independent | [@maxiboch](https://github.com/maxiboch) | maxiboch | Participant |

## Operations

| Meeting | Frequency | Duration | Purpose |
| - | - | - | - |
| Discussion | TBD | TBD | Use-case sharing, annotation review, open Q\&A |

Discord: [#tool-annotations-ig](https://discord.com/channels/1358869848138059966/1482836798517543073)

## Discussion Topics

The following SEPs and themes form the IG's initial discussion agenda. This list is not exhaustive and will evolve as the group identifies new areas of interest.

### Active SEPs Under Discussion

| SEP | Title | Status | Author |
| - | - | - | - |
| [SEP-1862](https://github.com/modelcontextprotocol/modelcontextprotocol/pull/1862) | Tool Resolution (preflight checks) | Draft | [@SamMorrowDrums](https://github.com/SamMorrowDrums) |
| [SEP-1913](https://github.com/modelcontextprotocol/modelcontextprotocol/pull/1913) | Trust and Sensitivity Annotations | Draft | [@SamMorrowDrums](https://github.com/SamMorrowDrums), [@rreichel3](https://github.com/rreichel3) |
| [SEP-1984](https://github.com/modelcontextprotocol/modelcontextprotocol/pull/1984) | Comprehensive Tool Annotations | Draft | [@sambhav](https://github.com/sambhav) |
| [SEP-2417](https://github.com/modelcontextprotocol/modelcontextprotocol/pull/2417) | Model Preferences for Tools | Draft | [@ProductOfAmerica](https://github.com/ProductOfAmerica) |

### Open Questions

* Should runtime annotations (annotations that change between invocations) be added to the protocol?
* Are additional static annotations worth standardizing, and which serve both server and client authors?
* Should tool *response* annotations be added to the protocol?
* How should annotations interact with trust, security, and human-in-the-loop requirements?
* What is the right level of granularity - a few well-defined hints vs. a richer, extensible vocabulary?

## Resources

* [Tool Annotations as Risk Vocabulary](https://blog.modelcontextprotocol.io/posts/2026-03-16-tool-annotations/) - blog post framing the motivation for this work
* [Experimental repo](https://github.com/modelcontextprotocol/experimental-ext-tool-annotations) - repository for the Tool Annotations Interest Group

## Changelog

| Date | Change |
| - | - |
| 2026-04-20 | Initial charter |